---
title: Project IDs for project tags
url: https://platform.claude.com/docs/en/manage-claude/project-tags/project-ids
description: Where to get claude.ai project IDs for the project tag endpoints, and how protected, upgraded, and archived projects behave.
featureMetadata:
  status: beta
  betaHeader: ce-project-tags-2026-10-09
---

This page lists the sources of project IDs for [project tags](https://platform.claude.com/docs/en/manage-claude/project-tags) and the kinds of project that need special handling.

## Sources of project IDs

<Warning>
  If you use the Compliance API, keep its `read:compliance_user_data` scope on a separate key, not on the one that sets project tags. A key with that scope can read every chat, file, and project in your organization.
</Warning>

For a classic project’s ID or for many IDs at once, use one of these sources:

* **Export CSV** on the [spend by project or tag](https://claude.ai/admin-settings/usage/projects) page under **Organization settings** in claude.ai

  * **What you need:** A role that can view spend by project
  * **What it lists:** Projects of both kinds with spend in the period that you choose, up to the last 30 days
  * **Where the ID is:** The **Project ID** column when you group by project

* [Get Chat Project Usage](https://platform.claude.com/docs/en/api/beta/organization/analytics/apps/chat/projects/list) for classic projects and [`GET /v1/organizations/analytics/projects`](https://platform.claude.com/docs/en/manage-claude/analytics-api#how-metrics-are-defined) for the new projects experience, in the [Claude Enterprise Analytics API](https://platform.claude.com/docs/en/manage-claude/analytics-api#get-access-to-the-claude-enterprise-analytics-api)

  * **What you need:** The Analytics API turned on and the `read:analytics` scope
  * **What it lists:** Projects with activity (for classic projects, chat activity) in the period that you ask for
  * **Where the ID is:** `project_id`

* [List projects](https://platform.claude.com/docs/en/api/compliance/apps/projects/list) in the [Compliance API](https://platform.claude.com/docs/en/manage-claude/compliance-api)

  * **What you need:** The Compliance API turned on and the `read:compliance_user_data` scope
  * **What it lists:** Every project, including deleted classic projects and projects that nobody has used
  * **Where the ID is:** `id`

The CSV file shows **Private project** in place of the name of any project that isn’t open to your whole organization.

If you can’t get a classic project’s ID, someone who can edit the project can tag it in claude.ai.

## Which ID and Admin API key to use

These cases affect which ID and which Admin API key a request needs:

* **Projects in the new projects experience:** `claude_project_id` in the response holds the project’s `chan_` ID.
* **Archived projects:** An archived classic project might be one that was upgraded. See [Upgraded projects](https://platform.claude.com/docs/en/manage-claude/project-tags/project-ids#upgraded-projects).
* **Projects in linked organizations:** Each Claude organization linked under a parent organization needs its own Admin API key.

## Projects protected with trusted devices

A project in the new projects experience can be protected so that people can use it only on a device that they registered as trusted. This affects project tags in these ways:

* An Admin API key isn’t tied to a device. Requests for such a project’s tags return the same `404` error as for a deleted project.
* The project keeps its tags.
* No API shows which projects are protected.

If **Require trusted devices** is on, a private project that someone creates on a trusted device can start out protected. The setting is under **Remote sessions** on the [Capabilities](https://claude.ai/admin-settings/capabilities) page under **Organization settings** in claude.ai. The project stays protected if your organization later turns the setting off.

## Upgraded projects

An upgrade archives the classic project and creates the upgraded project, a project in the new projects experience with its own ID. This affects project tags in these ways:

* **Both IDs work:** You can use either ID with these endpoints.
* **New work runs in the upgraded project:** To tag that work, use the upgraded project’s ID. A tag set with the classic ID after the upgrade stays on the classic project and doesn’t reach the upgraded project.
* **No field links the two IDs:** Copy the upgraded project’s ID from its claude.ai URL after `/project/` and before any question mark, or see [Sources of project IDs](https://platform.claude.com/docs/en/manage-claude/project-tags/project-ids#sources-of-project-ids).
* **Tags normally carry over:** The upgraded project normally gets the classic project’s tags. Projects upgraded on or before November 30, 2026, might need their tags added again.
* **Older chats and sessions stay:** Usage from chats and sessions that started before the upgrade still counts under the classic project and its tags.