---
title: Project tag rules and limits
url: https://platform.claude.com/docs/en/manage-claude/project-tags/rules-and-limits
description: The endpoints, limits, and rules of the Admin API for project tags, including archiving and report timing.
featureMetadata:
  status: beta
  betaHeader: ce-project-tags-2026-10-09
---

This page lists the rules and limits that apply when you manage [project tags](https://platform.claude.com/docs/en/manage-claude/project-tags) through the Admin API.

## Project tag endpoints

The API reference has each endpoint’s parameters and response. All paths are under `https://api.anthropic.com/v1/organizations/apps`:

| Endpoint | Request |
| ----- | ----- |
| [List Project Tag Keys](https://platform.claude.com/docs/en/api/beta/organization/apps/project_tag_keys/list) | `GET /project_tag_keys` |
| [Get Project Tag Key](https://platform.claude.com/docs/en/api/beta/organization/apps/project_tag_keys/retrieve) | `GET /project_tag_keys/{project_tag_key_id}` |
| [List Project Tag Values](https://platform.claude.com/docs/en/api/beta/organization/apps/project_tag_keys/values/list) | `GET /project_tag_keys/{project_tag_key_id}/values` |
| [Add Project Tag Value](https://platform.claude.com/docs/en/api/beta/organization/apps/project_tag_keys/values/create) | `POST /project_tag_keys/{project_tag_key_id}/values` |
| [Get Project Tags](https://platform.claude.com/docs/en/api/beta/organization/apps/projects/tags/retrieve) | `GET /projects/{claude_project_id}/tags` |
| [Update Project Tags](https://platform.claude.com/docs/en/api/beta/organization/apps/projects/tags/update) | `POST /projects/{claude_project_id}/tags` |

## Limits

Project tags have these limits:

| What | Limit |
| ----- | ----- |
| Active tag keys in an organization | 64 |
| Tags on a project after a request, including tags whose tag key is archived | 16 |
| Tag keys in one request to set tags, removals included | 64 |
| Active values on a tag key’s list | 250,000 |

## Rules for tag key names and values

These rules apply to the names and values that you send:

* **Exact match:** A name in `tags` must match a tag key’s `key` exactly, including case. The API compares values the same way. The same text in two Unicode forms counts as two values.

* **Characters:** A value must meet these rules:

  * It has 1–256 characters and can contain spaces and commas.
  * It can’t start or end with whitespace or start with `anthropic:`, ignoring case.
  * It can’t contain tabs, line breaks, other control characters, or invisible characters, such as zero-width spaces or the joiners inside combined emoji.

## If a tag key or a value is archived

Archiving changes no project: projects keep the tags that they have, and the API still returns them. What you can still do depends on what’s archived:

* **A value that a project already has:** Sending it again changes nothing and always succeeds, even if the tag key or the value is archived.
* **An archived tag key:** You can remove its value from a project. You can’t give a project a new value for it or add values to its list.
* **An archived value:** You can’t set it on a project that doesn’t already have it.
* **A tag key that was switched to any value:** It keeps its list, but the API doesn’t return that list. The values that are archived on the list stay refused.

## When reports show a project tag

A change can take some hours to reach reports. Until it does, reports can show later usage under the previous value or under no value. They usually correct this within 1 or 2 days.

## What an Admin API key can change

An Admin API key with the project tag scopes isn’t held to the limits that people have in claude.ai:

* **Projects that you can’t edit:** The Admin API key reads and sets tags on projects across its organization, private projects included, except [those that return a `404` error](https://platform.claude.com/docs/en/manage-claude/project-tags#which-projects-can-have-tags). In claude.ai, only people who can edit a project can set its tags.
* **Required tag keys:** The Admin API key can remove the value of a tag key that your organization requires on newly created projects. In claude.ai, people can change that value but not remove it. The API doesn’t say which tag keys are required.

An Admin API key with only `write:project_tags` still sees a project’s tags, because each request that sets or removes tags returns all of them.

## What stays in claude.ai

The Admin API can’t create tag keys or projects. An organization owner also does these tasks from the [tags page](https://claude.ai/admin-settings/tags) in claude.ai:

* Archive or restore a tag key
* Archive or restore a value on a tag key’s list
* Switch a tag key between **Predefined values only** and **Any value**
* Make a tag key required on newly created projects
* Allow a tag key on chats and sessions or require it on new ones

## Rate limits

These endpoints count toward your organization’s [Admin API rate limit](https://platform.claude.com/docs/en/manage-claude/user-management#rate-limits). Each request names one project or adds one value, so allow for that limit when you plan a bulk job.

For which errors to send again, see [A request returns a `429` or `503` error](https://platform.claude.com/docs/en/manage-claude/project-tags/troubleshooting#retryable-errors). For a project created moments ago, see [A request for one project or tag key returns a `404` error](https://platform.claude.com/docs/en/manage-claude/project-tags/troubleshooting#one-request-returns-404).

## Activity Feed activities

Each request that changes something adds one activity to your organization’s [Compliance API Activity Feed](https://platform.claude.com/docs/en/manage-claude/compliance-activity-feed). Its `type` is `claude_project_tag_key_values_updated` when you add a value and `claude_project_tags_updated` when you set or remove tags. For their fields, see [Query compliance activities](https://platform.claude.com/docs/en/api/compliance/activities/list).

If a request returns a `503` error but did make the change, the Activity Feed might have no activity for it.

## Rules for code that calls these endpoints

Follow these rules in code that calls the project tag endpoints:

* List your tag keys at the start of a run. If that request returns a `404` error, stop the run (see [Every request returns a `404` error](https://platform.claude.com/docs/en/manage-claude/project-tags/troubleshooting#every-request-returns-404)).
* Don’t store `allow_any_value` between runs. An owner can switch it at any time.
* Treat a project ID as an opaque string, and send it unchanged.